Chapter 01

Foreword

Chapter 01
57 min remaining

Over the past several months, AI agents have moved from experimental technology to infrastructure that enterprises use in production. Unlike traditional software that waits for human input, agents reason through problems, make decisions, and take action autonomously—handling everything from multi-step coding workflows to cross-functional business processes.

This shift toward automated workflows and multi-step agentic systems fundamentally changes what organizations require from AI: models that are secure when handling proprietary data, compliant with industry regulations, and robust against adversarial attacks like jailbreaks.

In partnership with research firm Material (opens in new tab), we surveyed over 500 technical leaders in the United States across company sizes and industries to understand how organizations are using agents today and where they see opportunity in 2026. What emerged is a clear picture of technology in transition: from task automation to strategic impact, from single-function pilots to cross-functional deployment, and from incremental efficiency to fundamental shifts in how work gets done.

The data shows this shift in concrete terms. According to our research, more than half of organizations (57%) now deploy agents for multi-stage workflows, including 16% that have progressed to cross-functional processes spanning multiple teams. In 2026, 81% plan to tackle more complex use cases—39% developing agents for multi-step processes and 29% deploying them for cross-functional projects.

Given the growth of agentic coding over the past 12 months, it's unsurprising that nearly 90% of organizations surveyed use AI to assist with coding today.

Organizations report AI agents free up more time across the entire development lifecycle—from planning and ideation (58%) to code generation, documentation, testing, and review (all at 59%).

The impact also extends well beyond software development. Beyond engineering, the highest-impact use cases include data analysis and report generation (60%) and internal process automation (48%), with 56% planning to implement agents for research and reporting over the next year. And 80% report these investments are already delivering measurable economic returns—not projected value or pilot results, but actual ROI.

Eight in 10 organizations believe AI agents have already delivered measurable ROI, with another 1 in 10 saying they expect them to deliver more economic impact in the future. The question facing leaders in 2026 isn't whether to adopt AI agents but how to scale them strategically while addressing integration challenges (46%), data quality requirements (42%), and change management needs (39%).

Read on to learn more about how today's leaders are building AI agents in the enterprise.

Survey methodology

In partnership with Material, Anthropic surveyed over 500 technical leaders across company sizes and industries in late 2025 to understand current AI agent adoption patterns and future plans. Respondents included engineering leaders, IT executives, and technical decision-makers from organizations ranging from startups to large enterprises across multiple sectors.