Outlooks and perspectives
Chapter 06Leading services providers see 2026 to mark AI agents' transition from pilots to production systems. Anthropic's 2025 Economic Index, (opens in new tab) which analyzed over 3.5 million Claude conversations, shows that shift is already underway—and reveals where agentic adoption succeeds and stalls.
Accenture: Conversational interfaces will define enterprise AI
In 2026, AI agents will become essential enterprise tools, handling complex workflows and team collaboration at scale. The key enabler: conversational interfaces that let users interact with AI through natural dialogue rather than rigid commands.
Standalone language models struggle with complex tasks because they lack external context and can't take action independently. Pairing them with conversational interfaces unlocks capabilities like coding through dialogue.
The technical challenge is resilience. Traditional stateless systems are optimized for scalability but lose context when disrupted. AI interactions need to tolerate interruptions—network glitches, user breaks, system restarts—while maintaining continuity, similar to how human conversations naturally resume after disruption.
Accenture's Center for Advanced AI is building infrastructure based on Model Context Protocol (MCP) to enable stateful, resilient AI communication with features like resumability, redelivery, and direct LLM sampling. The goal: agents that work seamlessly across platforms while preserving progress and context.
“2026 will separate enterprises that deployed AI agents from those that transformed around them. The ROI ceiling isn't set by the technology—it's set by the willingness to redistribute authority, redesign workflows, and trust intelligent systems with consequential decisions. Companies treating this as a technology implementation challenge will see incremental gains. Those recognizing it as a reinvention imperative will create compounding advantages that become impossible to replicate.”
Boston Consulting Group (BCG): 2026 will be the year agents drive real business impact
With low-value experimentation behind us, 2026 will mark the shift to agents driving measurable impact on business results beyond coding. Early successes have come from constrained agents—systems designed for specific, bounded tasks. Autonomous agents promise more scalability and flexibility, with the capacity to change how companies operate if built well.
This requires multiple changes happening simultaneously. Workers at all levels will need to reskill to collaborate with agents. Quality controls and managerial systems need to evolve to handle non-human work product. More agent-ready infrastructure will emerge—like remote MCP servers—making broader ecosystems accessible to agents. The first reliable agent-to-agent workflows will appear in consumer contexts before enterprise deployment. This increased connectivity will require companies to streamline and integrate their data, design their own agent ecosystems, and implement change programs spanning people, technology, and AI.
“If 2025 was the 'year of agents', 2026 will be the year we start to put them to work. The underlying AI models are racing ahead, but in the enterprise—legacy technology and processes lag behind. We find clients succeed and realize P&L impact faster when they focus on transforming their systems end-to-end with agents at the center, rather than as a tack-on to legacy processes. AI transformation must serve a business strategy, with the business challenges to solve as a North Star.”
Deloitte: Workforce transformation will determine who wins
Organizations will pivot from exploring agentic AI to scaling it in 2026 by redesigning workflows and entire business units. The hybrid human-machine workforce is coming into focus, but technical deployment is only half the challenge. The deeper risk is failing to sustain behavior change after workflows are transformed.
For enterprise AI programs to succeed, employees need to adopt new processes without regressing to old behaviors. This requires clear communication about how working with agents improves outcomes and enhances their workplace experience. It goes beyond training people to use new tools—organizations need to upskill their workforce and incentivize participation in transformed ways of working. Agent deployment and human behavior change need to happen in tandem.
“Even as organizations begin to unify their IT estate to capitalize on the capabilities agentic AI enables, they will also need to unify their workforce behind the transformation of work, generating buy-in and enthusiasm rather than skepticism and reluctance.”
Perspectives from Anthropic's 2025 Economic Index
Anthropic's 2025 Economic Index (opens in new tab) analyzed over 3.5 million anonymized Claude conversations to understand how AI is being used across industries. The findings reveal a clear pattern: enterprises are moving beyond experimentation toward systematic deployment, with usage concentrated in areas where AI capabilities are strongest and organizational barriers are lowest.
Enterprises are delegating, not collaborating
77% of business API usage shows automation patterns, meaning companies are handing off complete tasks to AI rather than using it as a collaborative assistant. This is significantly higher than consumer usage, which hovers around 50%. Enterprises are embedding AI into workflows as a workhorse, not necessarily as a thought partner. This aligns with our survey findings: 97% of respondents expect increased efficiency gains from their agentic deployments over the next 12 months.
Capability matters more than cost
The most expensive tasks have the highest usage rates. Businesses are deploying where model capabilities are strong and where automation creates real economic value. For technical decision makers, this suggests the ROI calculation should focus on business outcomes, not token costs. Complex code generation, multi-step research synthesis, and detailed document analysis all require more compute but deliver outsized returns when done well. Our survey with Material found similar sentiment: 96% of respondents felt optimistic about the business impact of AI agents at their company.
Context is the real bottleneck
Complex tasks require disproportionately more context to execute well. There's a stable relationship across tasks: every 1% increase in input context length is associated with a 0.38% increase in output quality and length. For some organizations, costly data modernization and investments to surface contextual information may be the primary bottleneck for AI adoption. Companies with fragmented or siloed data will struggle to unlock sophisticated AI use cases.
Usage is concentrated in predictable places
Nearly half of Claude's API traffic—44%—maps to computer and mathematical tasks. AI deployment succeeds where model capabilities are strong, deployment barriers are low, and employee adoption is quick. Tasks requiring regulatory approval, dispersed tacit knowledge, or capabilities AI can't handle see minimal adoption. Our survey reflects this pattern: nearly all organizations are adopting coding agents, followed by similarly quantitative tasks including supply chain optimization and financial planning.
The shift from augmentation to automation is accelerating
Over eight months, directive conversations—where users delegate complete tasks—jumped from 27% to 39%. This marks the first time automation usage exceeds augmentation. Whether this shift is driven by improving model capabilities or users learning to trust delegation, the direction is clear: enterprises are moving toward full task handoff. Our survey found the same: more than half of businesses already use AI agents to handle complex, multi-step workflows like customer service resolution and employee onboarding. These workflows often involve sensitive customer data, proprietary business logic, and access to internal systems—making trusted, secure AI technology essential for production deployment.
Geographic maturity predicts usage diversity
High-adoption regions show diverse AI applications across education, science, and business operations. Lower-adoption countries concentrate over 50% of usage on coding alone. As organizations mature in AI adoption, they tend to diversify beyond their initial use cases—something worth planning for.
The strategic takeaway
The biggest barriers to enterprise AI value aren't model capabilities or costs—they're organizational readiness, especially around data accessibility and context aggregation. Companies that invest in making their internal knowledge accessible to AI systems will be better positioned to capture value from increasingly capable models.
Additional resources
Setting your AI strategy for 2026? Check out other resources from our team:
Guides
- The Enterprise AI Transformation Guide: (opens in new tab) Learn how to accelerate the deployment and adoption of AI at your organization.
- Scaling Agentic Coding Across Your Organization: (opens in new tab) Learn best practices and guidance from our Applied AI and engineering teams about how to drive agentic coding adoption at your company.
- Building Effective AI Agents: (opens in new tab) Architecture Patterns and Implementation Frameworks: Learn how technical teams at Anthropic and other organizations are building agentic workflows, single-agent systems, and multi-agent solutions to power enterprise use cases. Includes real-world agentic architectures you can deploy today.
Blog articles
- Building AI agents for startups: (opens in new tab) Learn how leading startups like eSentire and Gradient Labs build and deploy AI to accelerate the software development lifecycle, scale operations with lean teams, and even prototype new products.
- Building AI agents in healthcare and life sciences: (opens in new tab) Learn how leading healthcare and life sciences organizations like Novo Nordisk and Pfizer build AI agents that expedite drug discovery and clinical trials, streamline operations, and ensure regulatory compliance at scale.
- Building AI agents for financial services: (opens in new tab) Learn how leading financial services institutions like NBIM and Intuit TurboTax build AI agents that combat fraud, improve customer experiences, and generate real-time market analysis.
Start building with Claude
Contact our Sales team (opens in new tab) to build agents that handle complex workflows on the Claude Developer Platform or integrate Claude directly into your development environment with Claude Code.