The current landscape
Chapter 02How organizations are deploying AI agents today.
More than half of businesses are deploying AI agents with multi-step workflows
Trend summary
Organizations are deploying AI agents for work that goes well beyond chat interfaces and single-step automation. More than half (57%) now use agents to handle multi-stage workflows, while 16% have progressed to cross-functional or end-to-end processes spanning multiple teams or business functions.
| Response | Startups & SMBs | Mid-Market | Enterprises | Total |
|---|---|---|---|---|
| Agents that perform single-step tasks | 5% | 11% | 9% | 10% |
| Agents that perform multi-step workflows within a single department | 32% | 28% | 28% | 29% |
| Agents that perform multi-step workflows across functions or end-to-end processes | 13% | 15% | 20% | 16% |
| Agents that perform multi-step workflows and operate autonomously on complex tasks with limited human oversight | 8% | 12% | 15% | 12% |
| Agents that perform multi-step workflows (aggregate of the above categories) | 53% | 55% | 62% | 57% |
Why this matters
The shift from task automation to process orchestration represents a fundamentally different use case—and a different value proposition. Organizations that master multi-stage and cross-functional agent deployments can unlock advantages in speed, consistency, and scale that simple automation can't. This is where AI moves from incremental efficiency gains to enabling new ways of working.
Nearly all organizations are adopting coding agents
Trend summary
More than 9 in 10 organizations now use AI to assist with coding. The vast majority (86%) have moved beyond experimentation and are deploying AI coding agents for production code, with enterprises leading adoption at 91% compared to 83% for small and mid-sized businesses. And 42% of organizations trust these agents to lead development work with human oversight, signaling a meaningful shift in how engineering teams are structured and how code gets written.
| Response | Startups & SMBs | Mid-Market | Enterprises | Total |
|---|---|---|---|---|
| To write small code snippets and get code suggestions | 28% | 34% | 32% | 32% |
| To write boilerplate code and suggest code snippets | 27% | 37% | 34% | 35% |
| To build complete features with limited human review | 32% | 44% | 39% | 40% |
| To guide critical architecture decisions | 27% | 34% | 41% | 35% |
| To lead development, with humans in the loop to review code and set strategy | 39% | 39% | 47% | 42% |
| We don't use AI agents at my organization, coding or otherwise | 27% | 15% | 9% | 14% |
| We use coding agents across the SDLC (aggregate of the above categories) | 73% | 86% | 91% | 86% |
Why this matters
AI coding agents have moved from experimental to mainstream, with the majority of organizations already deploying them in production environments. Organizations that embrace these tools strategically are accelerating delivery timelines, optimizing engineering resources, and freeing developers to focus on higher-value architectural and problem-solving work. The split between organizations that trust agents to lead versus assist reveals significant upside for those who invest in building expertise and establishing best practices early.
AI coding agents boost developer productivity
Trend summary
AI agents are increasing productivity across the entire development lifecycle, not just code generation. Organizations report time gains in four key areas at nearly identical rates: code generation (59%), research and documentation (59%), code review and testing (59%), and planning and ideation (58%).
| Response | Startups & SMBs | Mid-Market | Enterprises | Total |
|---|---|---|---|---|
| Bug fixing / debugging | 45% | 56% | 54% | 54% |
| Code generation | 40% | 63% | 62% | 59% |
| Planning and ideation | 45% | 59% | 61% | 58% |
| Reviewing and testing code | 44% | 61% | 61% | 59% |
| Code refactoring / modernization | 40% | 55% | 61% | 54% |
| Codebase navigation | 35% | 53% | 56% | 52% |
| Research and documentation | 49% | 62% | 57% | 59% |
Why this matters
The impact spans every phase of software development, which means teams can improve both engineering velocity and code quality simultaneously. Organizations that integrate AI agents across the full development process can compound these gains, turning what might be a 10-15% improvement in coding speed into meaningful acceleration of entire project timelines. The nearly even distribution across activities also suggests teams are finding value wherever they apply these tools, making this less about picking the "right" use case and more about systematic adoption.
Leaders favor hybrid approaches to agentic development over building from scratch
Trend summary
Most organizations (47%) take a hybrid approach to AI agents, combining off-the-shelf solutions with custom-built components. About one in five (21%) rely entirely on pre-built agents, while a similar share (20%) build their own using APIs, open-source models, or developer toolkits that require coding expertise.
| Response | Startups & SMBs | Mid-Market | Enterprises | Total |
|---|---|---|---|---|
| We both buy off-the-shelf solutions and build ones internally with APIs or developer toolkits | 33% | 47% | 54% | 47% |
| We primarily purchase off-the-shelf solutions | 21% | 21% | 20% | 21% |
| We build agents using APIs or developer toolkits | 25% | 20% | 18% | 20% |
Why this matters
The hybrid model dominance suggests no single approach delivers everything organizations need. Off-the-shelf agents get teams running quickly but often lack the customization required for specific workflows or proprietary systems. Fully custom builds offer control and differentiation but require significant engineering investment. Most organizations find value in the middle: using pre-built agents where they work well and investing development resources only where customization creates meaningful advantage.