Chapter 03

Going deeper

Chapter 03
48 min remaining

Expanding use cases and measuring ROI.

Agentic use cases are expanding beyond coding

Trend summary

Organizations expect AI agents to expand well beyond engineering and IT functions over the next 12 months. Research and reporting leads adoption plans at 56%—particularly among mid-market and enterprise organizations—followed by supply chain optimization, product development, and financial planning. The breadth of planned use cases signals a shift toward treating AI agents as enterprise-wide infrastructure rather than department-specific tools.

Chart: What types of agents does your organization intend to build in the next 12 months? (% of respondents)
ResponseStartups & SMBsMid-MarketEnterprisesTotal
Research and reporting44%57%58%56%
Supply chain optimization48%47%53%49%
Product development43%50%46%48%
Financial planning and analysis43%47%51%47%
Regulatory compliance37%40%45%41%
Recruitment36%36%44%39%
Vendor procurement31%31%29%31%

Why this matters

Research and reporting work spans every function and level of an organization, making it a high-leverage starting point that builds institutional comfort with AI agents before deploying them in more sensitive or complex workflows. Organizations that successfully implement agents for research and analysis can establish governance frameworks, build internal expertise, and demonstrate ROI in ways that accelerate adoption for higher-stakes use cases like financial planning or supply chain decisions. The cross-functional nature of these early deployments means capabilities compound across the business, not just within isolated teams.

In addition to coding, data analysis and process automation are the enterprise's most impactful agentic use cases

Trend summary

Beyond coding, the highest-impact AI agent use cases are data analysis and report generation (60% say this is one of the most impactful tasks) and internal process automation (48%). Enterprises are particularly bullish on data analysis and reporting, with 65% citing these as high-impact applications

Chart: Which of the following agentic tasks have been the most impactful for your organization? (% of respondents)
ResponseStartups & SMBsMid-MarketEnterprisesTotal
Data analysis and report generation60%56%65%60%
Internal process automation45%46%52%48%
Managing and summarizing internal knowledge bases43%39%43%41%
Complex customer query resolution33%34%37%35%
Competitor and market monitoring32%30%30%30%
Personalized content creation32%25%23%25%

Why this matters

Data analysis and reporting work touches every part of an organization—finance needs monthly reports, sales needs pipeline analysis, operations needs supply chain visibility. The enterprise enthusiasm is telling, as larger organizations typically have more data, more complex reporting requirements, and more people spending time on analysis work that agents can accelerate or automate entirely. Internal process automation delivers a different kind of value, reducing friction in repetitive workflows that slow teams down but don't require deep expertise. Organizations should prioritize use cases where agents can either amplify expert judgment (data analysis) or eliminate low-value work (process automation), rather than simply digitizing existing manual processes.

Efficiency gains are the primary unlock from AI agents

Trend summary

Organizations expect AI agents to deliver efficiency gains over the next 12 months, with 44% anticipating faster task completion. Enterprises also anticipate an additional benefit beyond velocity: measurable cost savings from their agent deployments.

Chart: What measurable outcomes does your organization expect from AI agents over the next 12 months? (% of respondents)
ResponseStartups & SMBsMid-MarketEnterprisesTotal
Increased efficiency / faster task completion41%46%42%44%
Higher quality / accuracy of outputs33%34%43%37%
Improved customer satisfaction / experience40%37%29%35%
Improved employee productivity or capacity32%31%39%34%
Cost savings / reduced operating expenses31%27%40%32%
Revenue growth or new revenue streams29%29%30%29%
Faster time-to-market for products or services23%27%28%27%
Stronger compliance or risk management20%27%18%23%
Creation of new products, services, or business models16%21%17%19%

Why this matters

The split between efficiency gains and cost savings reveals two distinct paths for AI agents today, and both create room for what comes next. Speed improvements help organizations do more with existing resources while cost savings, which enterprises are particularly positioned to capture at scale, come from reducing manual effort and avoiding expensive errors. As organizations mature their agent deployments, these gains unlock entirely new categories of work: comprehensive competitive analysis, continuous documentation, proactive customer outreach—efforts that weren't economically viable before. The organizations capturing the most value in 2026 will be pursuing opportunities that only exist because of compounding efficiency gains.

Leaders expect AI agents to drive ROI across the company

Trend summary

In 2026, software development (57%) and customer service (55%) are expected to see the greatest near-term impact from AI agents, with marketing and sales (46%) and supply chain, logistics, and operations (44%) close behind.

Chart: In what functional areas do you expect AI agents to have the biggest impact at your organization over the next 12 months? (% of respondents)
ResponseStartups & SMBsMid-MarketEnterprisesTotal
Software development41%60%61%57%
Customer service52%56%56%55%
Marketing and sales49%45%47%46%
Finance and accounting37%45%36%41%
Supply chain, logistics, and operations41%44%45%44%
HR and recruiting40%37%43%39%
Education and training31%33%42%36%
Legal and compliance20%18%24%20%

Why this matters

These four functions share key characteristics that make them ideal proving grounds for AI agents: they involve high-volume repetitive work, require fast iteration cycles, and have clear performance metrics that make ROI measurable. The proximity in expected impact across these functions—ranging from 44% to 57%—suggests we're seeing multiple viable entry points rather than one dominant use case.

80% of leaders say AI agents are delivering financial value today

Trend summary

The majority of organizations (80%) report that their AI agent investments are already delivering measurable economic impact today, and confidence is even higher looking forward—88% expect continued or increased returns. This isn't speculative ROI; most organizations are seeing concrete business value from their deployments.

Chart: To what extent do you agree or disagree with the following statements? Our investment in AI agents has already delivered measurable financial impact for our company (% of respondents)
ResponseStartups & SMBsMid-MarketEnterprisesTotal
Agree72%83%79%80%
Neutral19%11%16%14%
Disagree9%6%5%6%
Chart: To what extent to you agree or disagree with the following statements? Our investment in AI agents is expected to deliver measurable financial impact for our company in the future (% of respondents)
ResponseStartups & SMBsMid-MarketEnterprisesTotal
Agree79%87%93%88%
Neutral17%9%7%10%
Disagree4%3%1%3%

Why this matters

Organizations have moved past the proof-of-concept phase and into measurable returns, shifting the conversation from "should we invest?" to "how do we scale what's working?" These findings suggest that returns compound as organizations deploy agents across more use cases, refine their implementations, and build institutional knowledge. Early movers are building the expertise and infrastructure that will let them capture disproportionate value as the technology continues to mature.