Chapter 04

The path forward

Chapter 04
42 min remaining

Driving AI agent adoption in 2026.

Leaders are optimistic about the business impact of AI agents

Trend summary

Organizations across all segments expect AI agents to deliver meaningful business impact in 2026, with enterprises showing especially strong confidence in the technology's potential.

Chart: How optimistic are you about the role AI agents will play at your organization in 2026? Among decision makers who are director+ using only off-the-shelf AI agents (% of respondents)
ResponseStartups & SMBsMid-MarketEnterprisesTotal
Very optimistic78%38%64%54%
Somewhat optimistic22%53%36%42%
Neutral—3%—1%
Somewhat pessimistic—3%—1%
Too early to say—3%—1%

Why this matters

Enterprise optimism is a significant signal because larger organizations typically move more cautiously—they have longer evaluation cycles, stricter governance requirements, and higher bars for proof of value. When enterprises express strong confidence, it suggests they're seeing results at scale, not just in pilots. Their bullishness also tends to influence the broader market: enterprise adoption drives vendor investment in security, compliance, and integration capabilities that eventually benefit organizations of all sizes.

Data quality and integration are the biggest barriers to AI agent adoption

Trend summary

Integration and data quality challenges top the list of implementation barriers across organizations of all sizes. Nearly half (46%) cite integration with existing systems as a primary obstacle, while 42% point to data access and quality issues and 43% to implementation costs. Small and mid-sized businesses face a distinct challenge: they're significantly more likely to struggle with the human side of adoption, including employee resistance and training needs (51% compared to lower rates among larger enterprises).

Chart: Which of the following challenges has your organization encountered so far/do they anticipate encountering with deploying AI agents? (% of respondents)
ResponseStartups & SMBsMid-MarketEnterprisesTotal
Integration with existing systems44%46%46%46%
Data access / data quality33%46%40%42%
Cost of implementation48%43%40%43%
Employee resistance or training needs51%38%36%39%
Security or compliance concerns36%40%44%40%
Lack of internal expertise / skills40%35%33%35%
Unclear ROI or business case17%19%21%20%

Why this matters

These barriers are predictable and addressable, but they require different strategies depending on your organization's size and maturity. Enterprises need to prioritize technical integration and data infrastructure work upfront—treating AI deployment as a systems challenge, not just a software purchase. Organizations across segments that address both the technical and change management dimensions simultaneously will see faster time-to-value than those focused on technology alone.

AI agents are shifting employee time away from rote tasks and toward strategic work

Trend summary

Agents are shifting how employees spend their time—increasing focus on strategic work (66%), relationship building (60%), and skill development (70%) rather than routine execution.

Chart: What tasks do your employees spend more time on since deploying AI agents? (% of respondents)
ResponseStartups & SMBsMid-MarketEnterprisesTotal
Strategic / creative work57%65%70%66%
Relationship building with clients / colleagues52%62%58%60%
Learning new skills63%71%74%70%
Routine / repetitive tasks39%60%56%56%

Why this matters

This addresses one of the core questions about AI adoption: whether it primarily displaces work or elevates it. The data suggests organizations are seeing the latter—agents handling execution while humans focus on judgment, relationships, and learning. That shift has implications beyond productivity metrics: teams that spend more time on strategy and skill-building become more valuable over time, not less. Organizations should design agent deployments with this goal in mind, measuring not just task completion rates but whether people are working on progressively higher-leverage problems. The companies that use agents to develop their people while improving efficiency will build sustainable advantages over those focused solely on cost reduction.

8 in 10 businesses plan to implement more complex agents in 2026

Trend summary

The majority of organizations (81%) plan to move beyond simple task automation toward more complex AI projects in 2026, with enterprises leading this shift at 87% compared to 78% of SMBs. Looking at what "more complex" actually means: 39% expect to develop agents that handle multi-step processes, while 29% plan to deploy agents for cross-functional projects that span multiple teams or departments.

Chart: Over the next year, which best describes your organization's plans for building AI agents? (% of respondents)
ResponseStartups & SMBsMid-MarketEnterprisesTotal
Building agents for repetitive single-step tasks (e.g., data entry, basic customer queries)16%20%11%16%
Developing agents for multi-step processes within single departments43%40%35%39%
Deploying agents for cross-functional projects23%26%38%29%
Creating autonomous agents for strategic initiatives requiring minimal human oversight12%12%14%13%
We don't plan to build or implement AI agents7%2%2%3%
Using AI agents for multi-step tasks (aggregate of the above categories)77%78%87%81%

Why this matters

Organizations are preparing to tackle harder problems with AI—work that requires coordination across systems, functions, and decision points. The companies that identify their highest-leverage complex use cases now can build capabilities and institutional knowledge while others are still focused on basic automation. Think customer intelligence that informs sales strategy, contract lifecycle management that connects legal through procurement, or strategic planning agents that synthesize inputs from finance, operations, and product teams.